---
title: Apple Foundation Models
url: https://platform.claude.com/docs/en/cli-sdks-libraries/libraries/apple-foundation-models
description: Use Claude on Apple platforms through the Foundation Models framework with the Claude for Foundation Models Swift package.
featureMetadata:
  status: beta
  supportedModels:
    - claude-fable-5-2
    - claude-mythos-5-2
    - claude-fable-5-1
    - claude-mythos-5-1
    - claude-fable-5
    - claude-mythos-5
    - claude-mythos-preview
    - claude-opus-5-6
    - claude-opus-5-5
    - claude-opus-5
    - claude-sonnet-5-6
    - claude-sonnet-5-5
    - claude-sonnet-5
    - claude-haiku-5-5
    - claude-haiku-4-5-20251001
    - claude-opus-4-8
    - claude-opus-4-7
    - claude-opus-4-6
    - claude-sonnet-4-6
    - claude-opus-4-5-20251101
  supportedPlatforms:
    Claude API: beta
---

[Claude for Foundation Models](https://github.com/anthropics/ClaudeForFoundationModels) is a Swift package that makes Claude available as a server-side language model in Apple’s [Foundation Models](https://developer.apple.com/documentation/foundationmodels) framework. The package conforms Claude to the framework’s `LanguageModel` protocol, so you drive it with the same `LanguageModelSession` API you use for Apple’s on-device model: `respond(to:)`, streaming, guided generation, and tool calling all work the same way.

Requests go directly from your app to the Claude API; Apple is not in the request path and does not see prompts or responses. Usage is billed to your Anthropic account at [standard API pricing](https://platform.claude.com/docs/en/about-claude/pricing), so your organization needs an available credit balance or an active billing method. Your app determines when to use Claude and when to use Apple’s on-device model: pass whichever model you want to each session.

<Note>
  **Beta.** This package targets the Foundation Models server-side language model API introduced in the OS 27 betas. APIs might change during the beta.
</Note>

<Info>
  Claude for Foundation Models is **not** a general-purpose Messages API client. Its public surface is the Foundation Models provider conformance plus the types that configure it and report on it, such as `ClaudeLanguageModel`, `ClaudeModel`, `AuthMode`, `ClaudeServerTool`, and `ClaudeServerToolActivity`. For direct access to the Messages API in another language, see the [Client SDKs](https://platform.claude.com/docs/en/cli-sdks-libraries/overview#client-sdks).
</Info>

## Requirements

* iOS 27, macOS 27, visionOS 27, or watchOS 27 (all in beta): the OS releases whose Foundation Models framework supports server-side language models
* Xcode 27 (beta)
* To ship: [App Attest, or a proxy on your own back end](https://platform.claude.com/docs/en/cli-sdks-libraries/libraries/apple-foundation-models#authentication)
* To develop without App Attest, which doesn’t work in the Simulator: a [Developer API key scoped to one workspace](https://platform.claude.com/docs/en/manage-claude/api-keys#scope) from the [Claude Console](https://platform.claude.com/)

## Install the package

Add the package to your `Package.swift`:

```swift
dependencies: [
  .package(url: "https://github.com/anthropics/ClaudeForFoundationModels.git", from: "0.1.0")
]
```

Or in Xcode: **File** > **Add Package Dependencies…** and enter the repository URL.

Then add `ClaudeForFoundationModels` to your target’s dependencies and import it alongside `FoundationModels`:

```swift
import FoundationModels
import ClaudeForFoundationModels
```

## Quick start

`ClaudeLanguageModel` is the entry point. Pass it to `LanguageModelSession` and use the session exactly as you would with any Foundation Models provider:

```swift
import FoundationModels
import ClaudeForFoundationModels

let model = ClaudeLanguageModel(
  name: .sonnet5,
  auth: .apiKey(ProcessInfo.processInfo.environment["ANTHROPIC_API_KEY"] ?? "")
)

let session = LanguageModelSession(model: model)
let response = try await session.respond(to: "Plan a 4-day trip to Buenos Aires.")
print(response.content)
```

The initializer also accepts `baseURL` (default `https://api.anthropic.com`), `timeout`, and `serverTools` (see [Server-side tools](https://platform.claude.com/docs/en/cli-sdks-libraries/libraries/apple-foundation-models#server-side-tools)).

For a complete working program, the repository includes [`Examples/ClaudeExample`](https://github.com/anthropics/ClaudeForFoundationModels/tree/main/Examples/ClaudeExample), a runnable command-line target that streams a chat turn to the terminal, with a `--search` flag that enables server-side web search for the turn. Running it requires a macOS 27 host.

## Choosing a model

Model identifiers are values of `ClaudeModel`. Use a compiled-in constant, or construct one with explicit capabilities for an ID that isn’t compiled in (see [Capabilities](https://platform.claude.com/docs/en/cli-sdks-libraries/libraries/apple-foundation-models#capabilities)):

```swift
ClaudeLanguageModel(name: .opus5_5, auth: auth)
```

Constants mirror API model IDs (`.opus5` is `claude-opus-5`) and carry each model’s capabilities. New models ship as new constants in package releases; check `ClaudeModel` in Xcode for the current list, and the [Models overview](https://platform.claude.com/docs/en/models/overview) to compare models.

If you plan to ship with App Attest, see [Models and data retention](https://platform.claude.com/docs/en/manage-claude/app-attest#models-and-data-retention) before you choose a model.

### Capabilities

Each `ClaudeModel` declares what it accepts: sampling parameters, effort levels, adaptive thinking, structured output, and image input. The package uses this to determine which request fields to send, because sending a field a model rejects is a hard error. The constants carry the right capabilities. For an ID that isn’t compiled in, declare what the model accepts (there is deliberately no shorthand that guesses):

```swift
let model = ClaudeModel(
  id: "claude-experimental-x",
  capabilities: .init(samplingParams: false, effortLevels: [.low, .high])
)
ClaudeLanguageModel(name: model, auth: auth)
```

### Effort

Pin a Claude [effort level](https://platform.claude.com/docs/en/build-with-claude/effort) for every request with `fixedEffort:`. It takes precedence over the framework’s per-request reasoning hints. The framework’s named reasoning levels stop at high; to request more effort for a single request instead, pass a custom reasoning level naming the Claude effort (`.custom("xhigh")` or `.custom("max")`), which maps directly. When no effort is sent, the API uses the model’s default level, which differs by model (see [Effort levels](https://platform.claude.com/docs/en/build-with-claude/effort#effort-levels)):

```swift
ClaudeLanguageModel(name: .opus5_5, auth: auth, fixedEffort: .xhigh)
```

The level must be one the model accepts. Each `ClaudeModel` declares which of the five levels (`low`, `medium`, `high`, `xhigh`, `max`) its model takes, if any: some models don’t accept effort at all.

### When to use Claude versus the on-device model

Apple’s on-device model is fast, private, and available offline, but it is sized for lightweight tasks. Escalate to Claude when you need larger context, frontier reasoning, or server-side tools such as web search and code execution. Because both use the same `LanguageModelSession` API, you can switch by swapping the `model:` argument.

## Authentication

Set the credential with the `auth:` parameter. Use `.appAttest` to ship without a back end, `.proxied` to route requests through your own back end, or `.apiKey` to iterate during development.

### App Attest

Each installation of your app uses Apple’s [App Attest](https://developer.apple.com/documentation/devicecheck/establishing-your-app-s-integrity) service to prove that it is a genuine, unmodified build of the app you registered. Anthropic then issues the device a short-lived access token that bills usage to your workspace. The app ships no API key, and there is no proxy for you to operate.

App Attest authentication is available only when your app sends its requests to the Claude API at `api.anthropic.com`.

To ship without running a back end, use `.appAttest`:

```swift
ClaudeLanguageModel(
  name: .sonnet5,
  auth: .appAttest(clientID: "clid_...")
)
```

App Attest requires a physical device. The Simulator and hardware without a Secure Enclave can’t perform it. Use `.apiKey` while iterating in the Simulator and `.appAttest` when running on a device.

To set up App Attest, you need your Apple Developer Team ID and the admin role in your Claude Console organization. Configure your Xcode project and register your app in the [Claude Console](https://platform.claude.com/):

1. In Xcode, add the **App Attest** capability to your app target under **Signing & Capabilities**.
2. In the Claude Console, go to the [App integrations](https://platform.claude.com/keys/app-integrations) page (`platform.claude.com/keys/app-integrations`) and click **Create app integration**.
3. Enter a name. From the **Workspace** dropdown menu, select the workspace to bill for the app’s usage. App Attest doesn’t work in a workspace with [Anthropic Human Review](https://platform.claude.com/docs/en/manage-claude/enterprise-frontier-safeguards/human-review-and-access-transparency#turn-off-anthropic-human-review) turned off. Each app integration belongs to one workspace, which you can’t change later.
4. Enter your Apple Developer Team ID and one or more bundle IDs (up to 32), then click **Create app integration**.
5. Copy the client ID (`clid_...`) from the integration’s **Overview** tab.
6. In your app, pass the client ID to [`.appAttest(clientID:)`](https://platform.claude.com/docs/en/cli-sdks-libraries/libraries/apple-foundation-models#app-attest-production).

The first time your app uses Claude on a device, the app requests a challenge from Anthropic, attests the device with Apple’s `DCAppAttestService`, and exchanges the verified attestation for an access token. The Claude for Foundation Models package runs this flow automatically and requests new tokens as they expire; there is no attestation code for you to write.

Tokens are scoped to your workspace, expire after 1 hour, and can only [send messages](https://platform.claude.com/docs/en/api/messages/create) and [count tokens](https://platform.claude.com/docs/en/api/messages/count_tokens). They carry no end-user identity: App Attest identifies your app, not the person using it, so handle any per-user logic in your app.

To stop a compromised or retired app, revoke its integration. Revocation is permanent and covers every bundle ID in the integration. It revokes the integration’s outstanding tokens, and devices can no longer request new ones.

1. In the Claude Console, go to the [App integrations](https://platform.claude.com/keys/app-integrations) page (`platform.claude.com/keys/app-integrations`).
2. Find the integration. The list covers every workspace in your organization, and the **Workspace** column shows which one each integration belongs to. To narrow the list to one workspace, select it in the **Workspace** filter.
3. At the end of the integration’s row, open the **More actions** menu (three dots) and select **Revoke**, then confirm.

To restore access, create a new app integration and update your app to use its client ID.

### Proxy (production)

For production, route requests through your own back end with `.proxied`. The relay at `baseURL` adds the Claude API credential server-side, so the app ships no key. The `headers` you provide are sent on every request so your proxy can authorize the caller. Pass `[:]` if it needs none:

```swift
ClaudeLanguageModel(
  name: .sonnet5,
  auth: .proxied(headers: ["X-App-Token": "..."]),
  baseURL: URL(string: "https://api.example.com/claude")!
)
```

Your proxy receives standard [Messages API](https://platform.claude.com/docs/en/api/messages/create) requests and attaches a [Workload Identity Federation](https://platform.claude.com/docs/en/manage-claude/workload-identity-federation) access token or a Developer API key as `Authorization: Bearer <credential>`. It forwards them to `https://api.anthropic.com`.

### Developer API key (development)

<Warning>
  Anyone can extract the key from a shipped app and make requests billed to your account. Use `.apiKey` only in development, and switch to App Attest or a proxy before release.
</Warning>

Pass a [Developer API key scoped to one workspace](https://platform.claude.com/docs/en/manage-claude/api-keys#scope):

```swift
ClaudeLanguageModel(name: .sonnet5, auth: .apiKey("YOUR_API_KEY"))
```

## Streaming

`streamResponse(to:)` returns the response incrementally. Each element is a cumulative snapshot of the response so far, not a delta:

```swift
let stream = session.streamResponse(to: "Summarize today's top science stories.")
for try await partial in stream {
  print(partial.content)
}
```

## Structured output

Annotate a type with `@Generable` and request it with `generating:`. The model returns a value of that type through [structured outputs](https://platform.claude.com/docs/en/build-with-claude/structured-outputs):

```swift
@Generable
struct Trip {
  @Guide(description: "Destination city") var destination: String
  @Guide(description: "Length in days") var days: Int
}

let response = try await session.respond(to: "Plan a trip to Tokyo.", generating: Trip.self)
print(response.content.destination)
```

Structured output requires a model whose capabilities include it (all compiled-in constants do). If the chosen model does not, the package throws `LanguageModelError.unsupportedGenerationGuide` rather than silently degrading.

## Tool use

### Client-side tools

The framework’s `tools:` array works unchanged. Conform your types to `Tool`, pass them to `LanguageModelSession`, and the framework runs them on the device when Claude calls them. See [Tool use with Claude](https://platform.claude.com/docs/en/agents-and-tools/tool-use/overview).

```swift
let session = LanguageModelSession(model: model, tools: [FindRestaurantsTool()])
```

### Server-side tools

[Server tools](https://platform.claude.com/docs/en/agents-and-tools/tool-use/server-tools) (web search, web fetch, and code execution) run on Anthropic’s infrastructure within a single round trip, with nothing for the framework to call on the device. Configure them for each model with `serverTools:`:

```swift
let model = ClaudeLanguageModel(
  name: .sonnet5,
  auth: auth,
  serverTools: [
    .webSearch(maxUses: 5),
    .codeExecution,
  ]
)
```

`.webSearch` and `.webFetch` accept an optional `domains` filter, either `.allowing([...])` or `.blocking([...])`, and an optional `maxUses`.

<Note>
  `serverTools` is configured on `ClaudeLanguageModel` rather than on `LanguageModelSession` because the session type is Apple’s. To use different server-tool sets for each conversation, construct multiple `ClaudeLanguageModel` instances.
</Note>

`session.transcript.claudeServerToolActivities` lists every server tool call in the conversation as a `ClaudeServerToolActivity`. An activity’s `content` describes the call, such as a web search’s `query` and, once they arrive, its search results.

To show each call where it happened in a response, read the transcript’s response entries. In a `Transcript.Response` entry, each server tool call is an empty text segment. Pass each of the entry’s segments to its `claudeServerToolActivity(for:)` method, which returns a `ClaudeServerToolActivity` for a server tool call and `nil` for any other segment:

```swift
for case .response(let entry) in session.transcript {
  for segment in entry.segments {
    if let activity = entry.claudeServerToolActivity(for: segment) {
      if case .webSearch(let search) = activity.content { print("Searched for \(search.query)") }
    } else if case .text(let text) = segment {
      print(text.content)
    }
  }
}
```

If the model also calls one of your client-side tools in that turn, a server tool’s result can arrive in a later response. `claudeServerToolActivity(for:)` then returns the call with no `outcome`, and only `claudeServerToolActivities` pairs the call with its result.

## Images

Models whose capabilities include image input declare the framework’s vision capability. Pass image content through the framework’s standard session API; the package converts it to the Claude API’s image format. See [Vision](https://platform.claude.com/docs/en/build-with-claude/vision) for image requirements.

## Error handling

The package maps some Claude API errors onto Apple’s `LanguageModelError` cases:

* Rate limit errors (HTTP 429) and overloaded errors (HTTP 529) surface as `.rateLimited`.
* A request past the configured timeout surfaces as `.timeout`.
* A request over the API’s size limit (HTTP 413), or an invalid request whose error message contains the word `context`, surfaces as `.contextSizeExceeded`. The usual error for a prompt that’s too long surfaces as one of the other API errors that the next paragraph describes.

An authentication failure surfaces as `ClaudeError.missingCredential`, or as `ClaudeError.attestationFailed` when you use App Attest. Other API errors, such as an invalid request or a permission error, reach your app as an error type that the package doesn’t make public. Catch them with a general `catch`, and read `localizedDescription` for the API’s error message. Pattern-match to drive product flows:

```swift
do {
  let response = try await session.respond(to: prompt)
  print(response.content)
} catch ClaudeError.missingCredential {
  // Prompt for a Developer API key.
} catch let error as LanguageModelError {
  // Framework-shaped errors (rate limits, timeouts, guardrails, `.contextSizeExceeded`, decoding).
} catch {
  // Other `ClaudeError` cases, other API errors, and transport errors.
}
```

A common pattern is to catch `.rateLimited` and fall back to `SystemLanguageModel` for that turn, queue the request, or surface a retry affordance.

## Feature support

The package surfaces the Messages API capabilities that the Foundation Models provider protocol can express. Features with no representation in Apple’s protocol are not available through it, including:

* Prompt caching controls (the package applies prompt caching automatically; cache TTL and breakpoint placement are not configurable)
* Stop sequences
* Batch processing
* Files API
* Token counting
* Beta headers

## Additional resources

| Reference | Covers |
| ----- | ----- |
| [Apple Foundation Models documentation](https://developer.apple.com/documentation/foundationmodels) | `LanguageModelSession`, `@Generable`, `Transcript`, `Tool`, and the rest of the framework surface |
| [`ClaudeForFoundationModels` on GitHub](https://github.com/anthropics/ClaudeForFoundationModels) | Source, the runnable example, and the issue tracker |
| [Claude API reference](https://platform.claude.com/docs/en/api/overview) | The underlying Messages API |

The package is licensed under Apache 2.0. Bug reports are welcome through GitHub issues. External pull requests are not being accepted during the beta period.

## Availability

Apple Foundation Models are in beta on every model.

### API support

#### Claude API

| API | Status | Models |
| ----- | ----- | ----- |
| [Messages API](https://platform.claude.com/docs/en/build-with-claude/working-with-messages) | Beta | [All models](https://platform.claude.com/docs/en/models/overview) |